# typescript-lsp

TypeScript/JavaScript language server for Claude Code, providing code intelligence features like go-to-definition, find references, and error checking.

## Supported Extensions
`.ts`, `.tsx`, `.js`, `.jsx`, `.mts`, `.cts`, `.mjs`, `.cjs`

## Installation

Install the TypeScript language server globally via npm:

```bash
npm install -g typescript-language-server typescript
```

Or with yarn:

```bash
yarn global add typescript-language-server typescript
```

## More Information
- [typescript-language-server on npm](https://www.npmjs.com/package/typescript-language-server)
- [GitHub Repository](https://github.com/typescript-language-server/typescript-language-server)
